# commerce-common (package `commerce_common`)

The mechanisms both agent roles build on. The role packages (`shopping_agent`,
`merchant_agent`) add their types, prompts, tool contracts, and gates on top; the
runtimes import both. One module per mechanism:

| Module | Holds |
|---|---|
| `config.py` | `BaseAgentConfig`: identity, models, budgets, capabilities, memory, caps, long sessions; `append_only_history`, which picks the turn loop from the model |
| `fencing.py` | `Fence`: sanitizing and fencing text the model reads as data; chip hygiene |
| `memory.py` | `MemoryStore` contract, write filter, `validate_fact`, extraction, `MemoryRuntime` |
| `skills.py` | `SkillRegistry`: loads `SKILL.md` directories and renders the prompt index |
| `prompt_assembly.py` | Where the cache breakpoints go (static system block, tool array, the newest persisted message) and where the per-request context goes (a system message after the user's message each turn, or a second system block on earlier models) and its clock |
| `grounding.py` | `GroundingRule` and the matchers; `first_forced_tool`; earlier models only |
| `presentation.py` | `PresentationComponent`, `PresentationExtension`, `run_presentation`; `enrich_partial` for `ui_partial` frames |
| `delegation.py` | `DelegateExtension`: an isolated model task behind a tool |
| `execution.py` | `BaseToolExecutor`: dispatch, failure ladder, skills, presentation, delegates, memory; `split_status` (a call's `status` line, handed to the host) |
| `streaming.py` | `AgentEvent` (the event list is in the module docstring), `ToolOutcome`, `to_sse` |
| `turn.py` | Messages API turn helpers: user text, history compaction (earlier models), eager tool dispatch, `StreamedRound` (a round's `ui_partial` frames as it streams; an error result for unparsed input), `round_closes_turn` (earlier models: a round of rendered components and the chips ends the turn), tool-result blocks, usage, the model-call log record, the stop reasons that end a turn and their notice, transcript slice |
| `agent_sdk.py` | The SDK runtimes' shared plumbing and its `round_closes_turn` hook (needs `claude-agent-sdk`) |
| `mcp_server.py` | The MCP servers' shared plumbing: `registrar` (leaves out switched-off tools and the `status` argument) and the loopback bind guard (needs `mcp`) |
| `manifest.py` | Resolves a Managed Agents manifest; run by `scripts/deploy_managed_agent.sh` |
| `testing.py` | Scripted stand-ins for the streaming and `create` client calls, plus a spy memory store, for credential-free tests |
| `types.py` | `MemoryFact`, `MemoryCategory`, `ClockContext` |

Extras: `[sdk]` and `[mcp]` install the optional dependencies of `agent_sdk.py` and
`mcp_server.py`; `[examples]` adds what the example hosts import, and `requirements-dev.txt` pins the test tools.

Tests: `pytest commerce-common/tests`.
